# [Agent Name]

One-sentence description of what this agent does and who it's for.

---

## The scenario

Describe what's in the mock data and what situation the agent is handling.

- What does a human doing this job have open on their screen?
- What decision are they trying to make?

---

## How to run

```bash
./workshop breakout <name>
```

---

## What to tinker with

### Component selection

- Try adding [sub-agent X] — does it improve [specific thing]?
- Try removing [tool category Y] — what breaks?

### The system prompt

- [Specific thing to tune] — what changes?
- [Another specific thing] — does being explicit help?

### Good test prompts

- "The default task"
- "A variation that tests a different path"
- "Something that should be easy"
- "Something that should be hard"

---

## The edge case to watch

Describe the scenario where the obvious move is wrong. What does a lazy agent do? What does a well-prompted agent do? Where's the signal hidden in the data?
